# Best practices for skill creators
Source: https://agentskills.io/skill-creation/best-practices

How to write skills that are well-scoped and calibrated to the task.

## Start from real expertise

A common pitfall in skill creation is asking an LLM to generate a skill without providing domain-specific context — relying solely on the LLM's general training knowledge. The result is vague, generic procedures ("handle errors appropriately," "follow best practices for authentication") rather than the specific API patterns, edge cases, and project conventions that make a skill valuable.

Effective skills are grounded in real expertise. The key is feeding domain-specific context into the creation process.

### Extract from a hands-on task

Complete a real task in conversation with an agent, providing context, corrections, and preferences along the way. Then extract the reusable pattern into a skill. Pay attention to:

* **Steps that worked** — the sequence of actions that led to success
* **Corrections you made** — places where you steered the agent's approach (e.g., "use library X instead of Y," "check for edge case Z")
* **Input/output formats** — what the data looked like going in and coming out
* **Context you provided** — project-specific facts, conventions, or constraints the agent didn't already know

### Synthesize from existing project artifacts

When you have a body of existing knowledge, you can feed it into an LLM and ask it to synthesize a skill. A data-pipeline skill synthesized from your team's actual incident reports and runbooks will outperform one synthesized from a generic "data engineering best practices" article, because it captures *your* schemas, failure modes, and recovery procedures. The key is project-specific material, not generic references.

Good source material includes:

* Internal documentation, runbooks, and style guides
* API specifications, schemas, and configuration files
* Code review comments and issue trackers (captures recurring concerns and reviewer expectations)
* Version control history, especially patches and fixes (reveals patterns through what actually changed)
* Real-world failure cases and their resolutions

## Refine with real execution

The first draft of a skill usually needs refinement. Run the skill against real tasks, then feed the results — all of them, not just failures — back into the creation process. Ask: what triggered false positives? What was missed? What could be cut?

Even a single pass of execute-then-revise noticeably improves quality, and complex domains often benefit from several.

> [!TIP]
>
> Read agent execution traces, not just final outputs. If the agent wastes time on unproductive steps, common causes include instructions that are too vague (the agent tries several approaches before finding one that works), instructions that don't apply to the current task (the agent follows them anyway), or too many options presented without a clear default.

For a more structured approach to iteration, including test cases, assertions, and grading, see [Evaluating skill output quality](/skill-creation/evaluating-skills).

## Spending context wisely

Once a skill activates, its full `SKILL.md` body loads into the agent's context window alongside conversation history, system context, and other active skills. Every token in your skill competes for the agent's attention with everything else in that window.

### Add what the agent lacks, omit what it knows

Focus on what the agent *wouldn't* know without your skill: project-specific conventions, domain-specific procedures, non-obvious edge cases, and the particular tools or APIs to use. You don't need to explain what a PDF is, how HTTP works, or what a database migration does.

````markdown theme={null}
<!-- Too verbose — the agent already knows what PDFs are -->
## Extract PDF text

PDF (Portable Document Format) files are a common file format that contains
text, images, and other content. To extract text from a PDF, you'll need to
use a library. pdfplumber is recommended because it handles most cases well.

<!-- Better — jumps straight to what the agent wouldn't know on its own -->
## Extract PDF text

Use pdfplumber for text extraction. For scanned documents, fall back to
pdf2image with pytesseract.

```python
import pdfplumber

with pdfplumber.open("file.pdf") as pdf:
    text = pdf.pages[0].extract_text()
```
````

Ask yourself about each piece of content: "Would the agent get this wrong without this instruction?" If the answer is no, cut it. If you're unsure, test it. And if the agent already handles the entire task well without the skill, the skill may not be adding value. See [Evaluating skill output quality](/skill-creation/evaluating-skills) for how to test this systematically.

### Design coherent units

Deciding what a skill should cover is like deciding what a function should do: you want it to encapsulate a coherent unit of work that composes well with other skills. Skills scoped too narrowly force multiple skills to load for a single task, risking overhead and conflicting instructions. Skills scoped too broadly become hard to activate precisely. A skill for querying a database and formatting the results may be one coherent unit, while a skill that also covers database administration is probably trying to do too much.

### Aim for moderate detail

Overly comprehensive skills can hurt more than they help — the agent struggles to extract what's relevant and may pursue unproductive paths triggered by instructions that don't apply to the current task. Concise, stepwise guidance with a working example tends to outperform exhaustive documentation. When you find yourself covering every edge case, consider whether most are better handled by the agent's own judgment.

### Structure large skills with progressive disclosure

The [specification](/specification#progressive-disclosure) recommends keeping `SKILL.md` under 500 lines and 5,000 tokens — just the core instructions the agent needs on every run. When a skill legitimately needs more content, move detailed reference material to separate files in `references/` or similar directories.

The key is telling the agent *when* to load each file. "Read `references/api-errors.md` if the API returns a non-200 status code" is more useful than a generic "see references/ for details." This lets the agent load context on demand rather than up front, which is how [progressive disclosure](/specification#progressive-disclosure) is designed to work.

## Calibrating control

Not every part of a skill needs the same level of prescriptiveness. Match the specificity of your instructions to the fragility of the task.

### Match specificity to fragility

**Give the agent freedom** when multiple approaches are valid and the task tolerates variation. For flexible instructions, explaining *why* can be more effective than rigid directives — an agent that understands the purpose behind an instruction makes better context-dependent decisions. A code review skill can describe what to look for without prescribing exact steps:

```markdown theme={null}
## Code review process

1. Check all database queries for SQL injection (use parameterized queries)
2. Verify authentication checks on every endpoint
3. Look for race conditions in concurrent code paths
4. Confirm error messages don't leak internal details
```

**Be prescriptive** when operations are fragile, consistency matters, or a specific sequence must be followed:

````markdown theme={null}
## Database migration

Run exactly this sequence:

```bash
python scripts/migrate.py --verify --backup
```

Do not modify the command or add additional flags.
````

Most skills have a mix. Calibrate each part independently.

### Provide defaults, not menus

When multiple tools or approaches could work, pick a default and mention alternatives briefly rather than presenting them as equal options.

````markdown theme={null}
<!-- Too many options -->
You can use pypdf, pdfplumber, PyMuPDF, or pdf2image...

<!-- Clear default with escape hatch -->
Use pdfplumber for text extraction:

```python
import pdfplumber
```

For scanned PDFs requiring OCR, use pdf2image with pytesseract instead.
````

### Favor procedures over declarations

A skill should teach the agent *how to approach* a class of problems, not *what to produce* for a specific instance. Compare:

```markdown theme={null}
<!-- Specific answer — only useful for this exact task -->
Join the `orders` table to `customers` on `customer_id`, filter where
`region = 'EMEA'`, and sum the `amount` column.

<!-- Reusable method — works for any analytical query -->
1. Read the schema from `references/schema.yaml` to find relevant tables
2. Join tables using the `_id` foreign key convention
3. Apply any filters from the user's request as WHERE clauses
4. Aggregate numeric columns as needed and format as a markdown table
```

This doesn't mean skills can't include specific details — output format templates (see [Templates for output format](#templates-for-output-format)), constraints like "never output PII," and tool-specific instructions are all valuable. The point is that the *approach* should generalize even when individual details are specific.

## Patterns for effective instructions

These are reusable techniques for structuring skill content. Not every skill needs all of them — use the ones that fit your task.

### Gotchas sections

The highest-value content in many skills is a list of gotchas — environment-specific facts that defy reasonable assumptions. These aren't general advice ("handle errors appropriately") but concrete corrections to mistakes the agent will make without being told otherwise:

```markdown theme={null}
## Gotchas

- The `users` table uses soft deletes. Queries must include
  `WHERE deleted_at IS NULL` or results will include deactivated accounts.
- The user ID is `user_id` in the database, `uid` in the auth service,
  and `accountId` in the billing API. All three refer to the same value.
- The `/health` endpoint returns 200 as long as the web server is running,
  even if the database connection is down. Use `/ready` to check full
  service health.
```

Keep gotchas in `SKILL.md` where the agent reads them before encountering the situation. A separate reference file works if you tell the agent when to load it, but for non-obvious issues, the agent may not recognize the trigger.

> [!TIP]
>
> When an agent makes a mistake you have to correct, add the correction to the gotchas section. This is one of the most direct ways to improve a skill iteratively (see [Refine with real execution](#refine-with-real-execution)).

### Templates for output format

When you need the agent to produce output in a specific format, provide a template. This is more reliable than describing the format in prose, because agents pattern-match well against concrete structures. Short templates can live inline in `SKILL.md`; for longer templates, or templates only needed in certain cases, store them in `assets/` and reference them from `SKILL.md` so they only load when needed.

````markdown theme={null}
## Report structure

Use this template, adapting sections as needed for the specific analysis:

```markdown
# [Analysis Title]

## Executive summary
[One-paragraph overview of key findings]

## Key findings
- Finding 1 with supporting data
- Finding 2 with supporting data

## Recommendations
1. Specific actionable recommendation
2. Specific actionable recommendation
```
````

### Checklists for multi-step workflows

An explicit checklist helps the agent track progress and avoid skipping steps, especially when steps have dependencies or validation gates.

```markdown theme={null}
## Form processing workflow

Progress:
- [ ] Step 1: Analyze the form (run `scripts/analyze_form.py`)
- [ ] Step 2: Create field mapping (edit `fields.json`)
- [ ] Step 3: Validate mapping (run `scripts/validate_fields.py`)
- [ ] Step 4: Fill the form (run `scripts/fill_form.py`)
- [ ] Step 5: Verify output (run `scripts/verify_output.py`)
```

### Validation loops

Instruct the agent to validate its own work before moving on. The pattern is: do the work, run a validator (a script, a reference checklist, or a self-check), fix any issues, and repeat until validation passes.

```markdown theme={null}
## Editing workflow

1. Make your edits
2. Run validation: `python scripts/validate.py output/`
3. If validation fails:
   - Review the error message
   - Fix the issues
   - Run validation again
4. Only proceed when validation passes
```

A reference document can also serve as the "validator" — instruct the agent to check its work against the reference before finalizing.

### Plan-validate-execute

For batch or destructive operations, have the agent create an intermediate plan in a structured format, validate it against a source of truth, and only then execute.

```markdown theme={null}
## PDF form filling

1. Extract form fields: `python scripts/analyze_form.py input.pdf` → `form_fields.json`
   (lists every field name, type, and whether it's required)
2. Create `field_values.json` mapping each field name to its intended value
3. Validate: `python scripts/validate_fields.py form_fields.json field_values.json`
   (checks that every field name exists in the form, types are compatible, and
   required fields aren't missing)
4. If validation fails, revise `field_values.json` and re-validate
5. Fill the form: `python scripts/fill_form.py input.pdf field_values.json output.pdf`
```

The key ingredient is step 3: a validation script that checks the plan (`field_values.json`) against the source of truth (`form_fields.json`). Errors like "Field 'signature\_date' not found — available fields: customer\_name, order\_total, signature\_date\_signed" give the agent enough information to self-correct.

### Bundling reusable scripts

When [iterating on a skill](/skill-creation/evaluating-skills), compare the agent's execution traces across test cases. If you notice the agent independently reinventing the same logic each run — building charts, parsing a specific format, validating output — that's a signal to write a tested script once and bundle it in `scripts/`.

For more on designing and bundling scripts, see [Using scripts in skills](/skill-creation/using-scripts).

## Next steps

Once you have a working skill, two guides can help you refine it further:

* **[Evaluating skill output quality](/skill-creation/evaluating-skills)** — Set up test cases, grade results, and iterate systematically.
* **[Optimizing skill descriptions](/skill-creation/optimizing-descriptions)** — Test and improve your skill's `description` field so it triggers on the right prompts.