# Evaluating skill output quality
Source: https://agentskills.io/skill-creation/evaluating-skills

How to test whether your skill produces good outputs using eval-driven iteration.

You wrote a skill, tried it on a prompt, and it seemed to work. But does it work reliably — across varied prompts, in edge cases, better than no skill at all? Running structured evaluations (evals) answers these questions and gives you a feedback loop for improving the skill systematically.

## Designing test cases

A test case has three parts:

* **Prompt**: a realistic user message — the kind of thing someone would actually type.
* **Expected output**: a human-readable description of what success looks like.
* **Input files** (optional): files the skill needs to work with.

Store test cases in `evals/evals.json` inside your skill directory:

```json evals/evals.json theme={null}
{
  "skill_name": "csv-analyzer",
  "evals": [
    {
      "id": 1,
      "prompt": "I have a CSV of monthly sales data in data/sales_2025.csv. Can you find the top 3 months by revenue and make a bar chart?",
      "expected_output": "A bar chart image showing the top 3 months by revenue, with labeled axes and values.",
      "files": ["evals/files/sales_2025.csv"]
    },
    {
      "id": 2,
      "prompt": "there's a csv in my downloads called customers.csv, some rows have missing emails — can you clean it up and tell me how many were missing?",
      "expected_output": "A cleaned CSV with missing emails handled, plus a count of how many were missing.",
      "files": ["evals/files/customers.csv"]
    }
  ]
}
```

**Tips for writing good test prompts:**

* **Start with 2-3 test cases.** Don't over-invest before you've seen your first round of results. You can expand the set later.
* **Vary the prompts.** Use different phrasings, levels of detail, and formality. Some prompts should be casual ("hey can you clean up this csv"), others precise ("Parse the CSV at data/input.csv, drop rows where column B is null, and write the result to data/output.csv").
* **Cover edge cases.** Include at least one prompt that tests a boundary condition — a malformed input, an unusual request, or a case where the skill's instructions might be ambiguous.
* **Use realistic context.** Real users mention file paths, column names, and personal context. Prompts like "process this data" are too vague to test anything useful.

Don't worry about defining specific pass/fail checks yet — just the prompts and expected outputs. You'll add detailed checks (called assertions) after you see what the first run produces.

## Running evals

The core pattern is to run each test case twice: once **with the skill** and once **without it** (or with a previous version). This gives you a baseline to compare against.

### Workspace structure

Organize eval results in a workspace directory alongside your skill directory. Each pass through the full eval loop gets its own `iteration-N/` directory. Within that, each test case gets an eval directory with `with_skill/` and `without_skill/` subdirectories:

```
csv-analyzer/
├── SKILL.md
└── evals/
    └── evals.json
csv-analyzer-workspace/
└── iteration-1/
    ├── eval-top-months-chart/
    │   ├── with_skill/
    │   │   ├── outputs/       # Files produced by the run
    │   │   ├── timing.json    # Tokens and duration
    │   │   └── grading.json   # Assertion results
    │   └── without_skill/
    │       ├── outputs/
    │       ├── timing.json
    │       └── grading.json
    ├── eval-clean-missing-emails/
    │   ├── with_skill/
    │   │   ├── outputs/
    │   │   ├── timing.json
    │   │   └── grading.json
    │   └── without_skill/
    │       ├── outputs/
    │       ├── timing.json
    │       └── grading.json
    └── benchmark.json         # Aggregated statistics
```

The main file you author by hand is `evals/evals.json`. The other JSON files (`grading.json`, `timing.json`, `benchmark.json`) are produced during the eval process — by the agent, by scripts, or by you.

### Spawning runs

Each eval run should start with a clean context — no leftover state from previous runs or from the skill development process. This ensures the agent follows only what the `SKILL.md` tells it. In environments that support subagents (Claude Code, for example), this isolation comes naturally: each child task starts fresh. Without subagents, use a separate session for each run.

For each run, provide:

* The skill path (or no skill for the baseline)
* The test prompt
* Any input files
* The output directory

Here's an example of the instructions you'd give the agent for a single with-skill run:

```
Execute this task:
- Skill path: /path/to/csv-analyzer
- Task: I have a CSV of monthly sales data in data/sales_2025.csv.
  Can you find the top 3 months by revenue and make a bar chart?
- Input files: evals/files/sales_2025.csv
- Save outputs to: csv-analyzer-workspace/iteration-1/eval-top-months-chart/with_skill/outputs/
```

For the baseline, use the same prompt but without the skill path, saving to `without_skill/outputs/`.

When improving an existing skill, use the previous version as your baseline. Snapshot it before editing (`cp -r <skill-path> <workspace>/skill-snapshot/`), point the baseline run at the snapshot, and save to `old_skill/outputs/` instead of `without_skill/`.

### Capturing timing data

Timing data lets you compare how much time and tokens the skill costs relative to the baseline — a skill that dramatically improves output quality but triples token usage is a different trade-off than one that's both better and cheaper. When each run completes, record the token count and duration:

```json timing.json theme={null}
{
  "total_tokens": 84852,
  "duration_ms": 23332
}
```

> [!TIP]
>
> In Claude Code, when a subagent task finishes, the [task completion notification](https://platform.claude.com/docs/en/agent-sdk/typescript#sdk-task-notification-message) includes `total_tokens` and `duration_ms`. Save these values immediately — they aren't persisted anywhere else.

## Writing assertions

Assertions are verifiable statements about what the output should contain or achieve. Add them after you see your first round of outputs — you often don't know what "good" looks like until the skill has run.

Good assertions:

* `"The output file is valid JSON"` — programmatically verifiable.
* `"The bar chart has labeled axes"` — specific and observable.
* `"The report includes at least 3 recommendations"` — countable.

Weak assertions:

* `"The output is good"` — too vague to grade.
* `"The output uses exactly the phrase 'Total Revenue: $X'"` — too brittle; correct output with different wording would fail.

Not everything needs an assertion. Some qualities — writing style, visual design, whether the output "feels right" — are hard to decompose into pass/fail checks. These are better caught during [human review](#reviewing-results-with-a-human). Reserve assertions for things that can be checked objectively.

Add assertions to each test case in `evals/evals.json`:

```json evals/evals.json highlight={9-14} theme={null}
{
  "skill_name": "csv-analyzer",
  "evals": [
    {
      "id": 1,
      "prompt": "I have a CSV of monthly sales data in data/sales_2025.csv. Can you find the top 3 months by revenue and make a bar chart?",
      "expected_output": "A bar chart image showing the top 3 months by revenue, with labeled axes and values.",
      "files": ["evals/files/sales_2025.csv"],
      "assertions": [
        "The output includes a bar chart image file",
        "The chart shows exactly 3 months",
        "Both axes are labeled",
        "The chart title or caption mentions revenue"
      ]
    }
  ]
}
```

## Grading outputs

Grading means evaluating each assertion against the actual outputs and recording **PASS** or **FAIL** with specific evidence. The evidence should quote or reference the output, not just state an opinion.

The simplest approach is to give the outputs and assertions to an LLM and ask it to evaluate each one. For assertions that can be checked by code (valid JSON, correct row count, file exists with expected dimensions), use a verification script — scripts are more reliable than LLM judgment for mechanical checks and reusable across iterations.

```json grading.json theme={null}
{
  "assertion_results": [
    {
      "text": "The output includes a bar chart image file",
      "passed": true,
      "evidence": "Found chart.png (45KB) in outputs directory"
    },
    {
      "text": "The chart shows exactly 3 months",
      "passed": true,
      "evidence": "Chart displays bars for March, July, and November"
    },
    {
      "text": "Both axes are labeled",
      "passed": false,
      "evidence": "Y-axis is labeled 'Revenue ($)' but X-axis has no label"
    },
    {
      "text": "The chart title or caption mentions revenue",
      "passed": true,
      "evidence": "Chart title reads 'Top 3 Months by Revenue'"
    }
  ],
  "summary": {
    "passed": 3,
    "failed": 1,
    "total": 4,
    "pass_rate": 0.75
  }
}
```

### Grading principles

* **Require concrete evidence for a PASS.** Don't give the benefit of the doubt. If an assertion says "includes a summary" and the output has a section titled "Summary" with one vague sentence, that's a FAIL — the label is there but the substance isn't.
* **Review the assertions themselves, not just the results.** While grading, notice when assertions are too easy (always pass regardless of skill quality), too hard (always fail even when the output is good), or unverifiable (can't be checked from the output alone). Fix these for the next iteration.

> [!TIP]
>
> For comparing two skill versions, try **blind comparison**: present both outputs to an LLM judge without revealing which came from which version. The judge scores holistic qualities — organization, formatting, usability, polish — on its own rubric, free from bias about which version "should" be better. This complements assertion grading: two outputs might both pass all assertions but differ significantly in overall quality.

## Aggregating results

Once every run in the iteration is graded, compute summary statistics per configuration and save them to `benchmark.json` alongside the eval directories (e.g., `csv-analyzer-workspace/iteration-1/benchmark.json`):

```json benchmark.json theme={null}
{
  "run_summary": {
    "with_skill": {
      "pass_rate": { "mean": 0.83, "stddev": 0.06 },
      "time_seconds": { "mean": 45.0, "stddev": 12.0 },
      "tokens": { "mean": 3800, "stddev": 400 }
    },
    "without_skill": {
      "pass_rate": { "mean": 0.33, "stddev": 0.10 },
      "time_seconds": { "mean": 32.0, "stddev": 8.0 },
      "tokens": { "mean": 2100, "stddev": 300 }
    },
    "delta": {
      "pass_rate": 0.50,
      "time_seconds": 13.0,
      "tokens": 1700
    }
  }
}
```

The `delta` tells you what the skill costs (more time, more tokens) and what it buys (higher pass rate). A skill that adds 13 seconds but improves pass rate by 50 percentage points is probably worth it. A skill that doubles token usage for a 2-point improvement might not be.

> [!NOTE]
>
> Standard deviation (`stddev`) is only meaningful with multiple runs per eval. In early iterations with just 2-3 test cases and single runs, focus on the raw pass counts and the delta — the statistical measures become useful as you expand the test set and run each eval multiple times.

## Analyzing patterns

Aggregate statistics can hide important patterns. After computing the benchmarks:

* **Remove or replace assertions that always pass in both configurations.** These don't tell you anything useful — the model handles them fine without the skill. They inflate the with-skill pass rate without reflecting actual skill value.
* **Investigate assertions that always fail in both configurations.** Either the assertion is broken (asking for something the model can't do), the test case is too hard, or the assertion is checking for the wrong thing. Fix these before the next iteration.
* **Study assertions that pass with the skill but fail without.** This is where the skill is clearly adding value. Understand *why* — which instructions or scripts made the difference?
* **Tighten instructions when results are inconsistent across runs.** If the same eval passes sometimes and fails others (reflected as high `stddev` in the benchmark), the eval may be flaky (sensitive to model randomness), or the skill's instructions may be ambiguous enough that the model interprets them differently each time. Add examples or more specific guidance to reduce ambiguity.
* **Check time and token outliers.** If one eval takes 3x longer than the others, read its execution transcript (the full log of what the model did during the run) to find the bottleneck.

## Reviewing results with a human

Assertion grading and pattern analysis catch a lot, but they only check what you thought to write assertions for. A human reviewer brings a fresh perspective — catching issues you didn't anticipate, noticing when the output is technically correct but misses the point, or spotting problems that are hard to express as pass/fail checks. For each test case, review the actual outputs alongside the grades.

Record specific feedback for each test case and save it in the workspace (e.g., as a `feedback.json` alongside the eval directories):

```json feedback.json theme={null}
{
  "eval-top-months-chart": "The chart is missing axis labels and the months are in alphabetical order instead of chronological.",
  "eval-clean-missing-emails": ""
}
```

"The chart is missing axis labels" is actionable; "looks bad" is not. Empty feedback means the output looked fine — that test case passed your review. During the [iteration step](#iterating-on-the-skill), focus your improvements on the test cases where you had specific complaints.

## Iterating on the skill

After grading and reviewing, you have three sources of signal:

* **Failed assertions** point to specific gaps — a missing step, an unclear instruction, or a case the skill doesn't handle.
* **Human feedback** points to broader quality issues — the approach was wrong, the output was poorly structured, or the skill produced a technically correct but unhelpful result.
* **Execution transcripts** reveal *why* things went wrong. If the agent ignored an instruction, the instruction may be ambiguous. If the agent spent time on unproductive steps, those instructions may need to be simplified or removed.

The most effective way to turn these signals into skill improvements is to give all three — along with the current `SKILL.md` — to an LLM and ask it to propose changes. The LLM can synthesize patterns across failed assertions, reviewer complaints, and transcript behavior that would be tedious to connect manually. When prompting the LLM, include these guidelines:

* **Generalize from feedback.** The skill will be used across many different prompts, not just the test cases. Fixes should address underlying issues broadly rather than adding narrow patches for specific examples.
* **Keep the skill lean.** Fewer, better instructions often outperform exhaustive rules. If transcripts show wasted work (unnecessary validation, unneeded intermediate outputs), remove those instructions. If pass rates plateau despite adding more rules, the skill may be over-constrained — try removing instructions and see if results hold or improve.
* **Explain the why.** Reasoning-based instructions ("Do X because Y tends to cause Z") work better than rigid directives ("ALWAYS do X, NEVER do Y"). Models follow instructions more reliably when they understand the purpose.
* **Bundle repeated work.** If every test run independently wrote a similar helper script (a chart builder, a data parser), that's a signal to bundle the script into the skill's `scripts/` directory. See [Using scripts](/skill-creation/using-scripts) for how to do this.

### The loop

1. Give the eval signals and current `SKILL.md` to an LLM and ask it to propose improvements.
2. Review and apply the changes.
3. Rerun all test cases in a new `iteration-<N+1>/` directory.
4. Grade and aggregate the new results.
5. Review with a human. Repeat.

Stop when you're satisfied with the results, feedback is consistently empty, or you're no longer seeing meaningful improvement between iterations.

> [!TIP]
>
> The [`skill-creator`](https://github.com/anthropics/skills/tree/main/skills/skill-creator) Skill automates much of this workflow — running evals, grading assertions, aggregating benchmarks, and presenting results for human review.