# Optimizing skill descriptions
Source: https://agentskills.io/skill-creation/optimizing-descriptions

How to improve your skill's description so it triggers reliably on relevant prompts.

A skill only helps if it gets activated. The `description` field in your `SKILL.md` frontmatter is the primary mechanism agents use to decide whether to load a skill for a given task. An under-specified description means the skill won't trigger when it should; an over-broad description means it triggers when it shouldn't.

This guide covers how to systematically test and improve your skill's description for triggering accuracy.

## How skill triggering works

Agents use [progressive disclosure](/specification#progressive-disclosure) to manage context. At startup, they load only the `name` and `description` of each available skill — just enough to decide when a skill might be relevant. When a user's task matches a description, the agent reads the full `SKILL.md` into context and follows its instructions.

This means the description carries the entire burden of triggering. If the description doesn't convey when the skill is useful, the agent won't know to reach for it.

One important nuance: agents typically only consult skills for tasks that require knowledge or capabilities beyond what they can handle alone. A simple, one-step request like "read this PDF" may not trigger a PDF skill even if the description matches perfectly, because the agent can handle it with basic tools. Tasks that involve specialized knowledge — an unfamiliar API, a domain-specific workflow, or an uncommon format — are where a well-written description can make the difference.

## Writing effective descriptions

Before testing, it helps to know what a good description looks like. A few principles:

* **Use imperative phrasing.** Frame the description as an instruction to the agent: "Use this skill when..." rather than "This skill does..." The agent is deciding whether to act, so tell it when to act.
* **Focus on user intent, not implementation.** Describe what the user is trying to achieve, not the skill's internal mechanics. The agent matches against what the user asked for.
* **Err on the side of being pushy.** Explicitly list contexts where the skill applies, including cases where the user doesn't name the domain directly: "even if they don't explicitly mention 'CSV' or 'analysis.'"
* **Keep it concise.** A few sentences to a short paragraph is usually right — long enough to cover the skill's scope, short enough that it doesn't bloat the agent's context across many skills. The [specification](/specification#description-field) enforces a hard limit of 1024 characters.

## Designing trigger eval queries

To test triggering, you need a set of eval queries — realistic user prompts labeled with whether they should or shouldn't trigger your skill.

```json eval_queries.json theme={null}
[
  { "query": "I've got a spreadsheet in ~/data/q4_results.xlsx with revenue in col C and expenses in col D — can you add a profit margin column and highlight anything under 10%?", "should_trigger": true },
  { "query": "whats the quickest way to convert this json file to yaml", "should_trigger": false }
]
```

Aim for about 20 queries: 8-10 that should trigger and 8-10 that shouldn't.

### Should-trigger queries

These test whether the description captures the skill's scope. Vary them along several axes:

* **Phrasing**: some formal, some casual, some with typos or abbreviations.
* **Explicitness**: some name the skill's domain directly ("analyze this CSV"), others describe the need without naming it ("my boss wants a chart from this data file").
* **Detail**: mix terse prompts with context-heavy ones — a short "analyze my sales CSV and make a chart" alongside a longer message with file paths, column names, and backstory.
* **Complexity**: vary the number of steps and decision points. Include single-step tasks alongside multi-step workflows to test whether the agent can discern the skill is relevant when the task it addresses is buried in a larger chain.

The most useful should-trigger queries are ones where the skill would help but the connection isn't obvious from the query alone. These are the cases where description wording makes the difference — if the query already asks for exactly what the skill does, any reasonable description would trigger.

### Should-not-trigger queries

The most valuable negative test cases are **near-misses** — queries that share keywords or concepts with your skill but actually need something different. These test whether the description is precise, not just broad.

For a CSV analysis skill, weak negative examples would be:

* `"Write a fibonacci function"` — obviously irrelevant, tests nothing.
* `"What's the weather today?"` — no keyword overlap, too easy.

Strong negative examples:

* `"I need to update the formulas in my Excel budget spreadsheet"` — shares "spreadsheet" and "data" concepts, but needs Excel editing, not CSV analysis.
* `"can you write a python script that reads a csv and uploads each row to our postgres database"` — involves CSV, but the task is database ETL, not analysis.

### Tips for realism

Real user prompts contain context that generic test queries lack. Include:

* File paths (`~/Downloads/report_final_v2.xlsx`)
* Personal context (`"my manager asked me to..."`)
* Specific details (column names, company names, data values)
* Casual language, abbreviations, and occasional typos

## Testing whether a description triggers

The basic approach: run each query through your agent with the skill installed and observe whether the agent invokes it. Make sure the skill is registered and discoverable by your agent — how this works varies by client (e.g., a skills directory, a configuration file, or a CLI flag).

Most agent clients provide some form of observability — execution logs, tool call histories, or verbose output — that lets you see which skills were consulted during a run. Check your client's documentation for details. The skill triggered if the agent loaded your skill's `SKILL.md`; it didn't trigger if the agent proceeded without consulting it.

A query "passes" if:

* `should_trigger` is `true` and the skill was invoked, or
* `should_trigger` is `false` and the skill was not invoked.

### Running multiple times

Model behavior is nondeterministic — the same query might trigger the skill on one run but not the next. Run each query multiple times (3 is a reasonable starting point) and compute a **trigger rate**: the fraction of runs where the skill was invoked.

A should-trigger query passes if its trigger rate is above a threshold (0.5 is a reasonable default). A should-not-trigger query passes if its trigger rate is below that threshold.

With 20 queries at 3 runs each, that's 60 invocations. You'll want to script this. Here's the general structure — replace the `claude` invocation and detection logic in `check_triggered` with whatever your agent client provides:

```bash theme={null}
#!/bin/bash
QUERIES_FILE="${1:?Usage: $0 <queries.json>}"
SKILL_NAME="my-skill"
RUNS=3

# This example uses Claude Code's JSON output to check for Skill tool calls.
# Replace this function with detection logic for your agent client.
# Should return 0 (success) if the skill was invoked, 1 otherwise.
check_triggered() {
  local query="$1"
  claude -p "$query" --output-format json 2>/dev/null \
    | jq -e --arg skill "$SKILL_NAME" \
      'any(.messages[].content[]; .type == "tool_use" and .name == "Skill" and .input.skill == $skill)' \
      > /dev/null 2>&1
}

count=$(jq length "$QUERIES_FILE")
for i in $(seq 0 $((count - 1))); do
  query=$(jq -r ".[$i].query" "$QUERIES_FILE")
  should_trigger=$(jq -r ".[$i].should_trigger" "$QUERIES_FILE")
  triggers=0

  for run in $(seq 1 $RUNS); do
    check_triggered "$query" && triggers=$((triggers + 1))
  done

  jq -n \
    --arg query "$query" \
    --argjson should_trigger "$should_trigger" \
    --argjson triggers "$triggers" \
    --argjson runs "$RUNS" \
    '{query: $query, should_trigger: $should_trigger, triggers: $triggers, runs: $runs, trigger_rate: ($triggers / $runs)}'
done | jq -s '.'
```

> [!TIP]
>
> If your agent client supports it, you can stop a run early once the outcome is clear — the agent either consulted the skill or started working without it. This can significantly reduce the time and cost of running the full eval set.

## Avoiding overfitting with train/validation splits

If you optimize the description against all your queries, you risk overfitting — crafting a description that works for these specific phrasings but fails on new ones.

The solution is to split your query set:

* **Train set (\~60%)**: the queries you use to identify failures and guide improvements.
* **Validation set (\~40%)**: queries you set aside and only use to check whether improvements generalize.

Make sure both sets contain a proportional mix of should-trigger and should-not-trigger queries — don't accidentally put all the positives in one set. Shuffle randomly and keep the split fixed across iterations so you're comparing apples to apples.

If you're using a script like the one [above](#running-multiple-times), you can split your queries into two files — `train_queries.json` and `validation_queries.json` — and run the script against each one separately.

## The optimization loop

1. **Evaluate** the current description on both *train and validation sets*. The train results guide your changes; the validation results tell you whether those changes are generalizing.
2. **Identify failures** in the *train set*: which should-trigger queries didn't trigger? Which should-not-trigger queries did?
   * Only use train set failures to guide your changes — whether you're revising the description yourself or prompting an LLM, keep validation set results out of the process.
3. **Revise the description.** Focus on generalizing:
   * If should-trigger queries are failing, the description may be too narrow. Broaden the scope or add context about when the skill is useful.
   * If should-not-trigger queries are false-triggering, the description may be too broad. Add specificity about what the skill does *not* do, or clarify the boundary between this skill and adjacent capabilities.
   * Avoid adding specific keywords from failed queries — that's overfitting. Instead, find the general category or concept those queries represent and address that.
   * If you're stuck after several iterations, try a structurally different approach to the description rather than incremental tweaks. A different framing or sentence structure may break through where refinement can't.
   * Check that the description stays under the 1024-character limit — descriptions tend to grow during optimization.
4. **Repeat** steps 1-3 until all *train set* queries pass or you stop seeing meaningful improvement.
5. **Select the best iteration** by its validation pass rate — the fraction of queries in the *validation set* that passed. Note that the best description may not be the last one you produced; an earlier iteration might have a higher validation pass rate than later ones that overfit to the train set.

Five iterations is usually enough. If performance isn't improving, the issue may be with the queries (too easy, too hard, or poorly labeled) rather than the description.

> [!TIP]
>
> The [`skill-creator`](https://github.com/anthropics/skills/tree/main/skills/skill-creator) Skill automates this loop end-to-end: it splits the eval set, evaluates trigger rates in parallel, proposes description improvements using Claude, and generates a live HTML report you can watch as it runs.

## Applying the result

Once you've selected the best description:

1. Update the `description` field in your `SKILL.md` frontmatter.
2. Verify the description is under the [1024-character limit](/specification#description-field).
3. Verify the description triggers as expected. Try a few prompts manually as a quick sanity check. For a more rigorous test, write 5-10 fresh queries (a mix of should-trigger and should-not-trigger) and run them through the eval script — since these queries were never part of the optimization process, they give you an honest check on whether the description generalizes.

Before and after:

```yaml theme={null}
# Before
description: Process CSV files.

# After
description: >
  Analyze CSV and tabular data files — compute summary statistics,
  add derived columns, generate charts, and clean messy data. Use this
  skill when the user has a CSV, TSV, or Excel file and wants to
  explore, transform, or visualize the data, even if they don't
  explicitly mention "CSV" or "analysis."
```

The improved description is more specific about what the skill does (summary stats, derived columns, charts, cleaning) and broader about when it applies (CSV, TSV, Excel; even without explicit keywords).

## Next steps

Once your skill triggers reliably, you'll want to evaluate whether it produces good outputs. See [Evaluating skill output quality](/skill-creation/evaluating-skills) for how to set up test cases, grade results, and iterate.