# Quickstart
Source: https://agentskills.io/skill-creation/quickstart

Create your first Agent Skill and see it work in VS Code.

In this tutorial, you'll create a skill that gives an agent the capability to roll dice using a random number generator.

## Prerequisites

* [VS Code](https://code.visualstudio.com/) with [GitHub Copilot](https://marketplace.visualstudio.com/items?itemName=GitHub.copilot)

> [!NOTE]
>
> This tutorial uses VS Code, but Agent Skills are an open format. The same skill works in any compatible agent, including Claude Code and OpenAI Codex.

## Create the skill

A skill is a folder containing a `SKILL.md` file. VS Code looks for skills in `.agents/skills/` by default. Create `.agents/skills/roll-dice/SKILL.md` in your project:

````markdown .agents/skills/roll-dice/SKILL.md theme={null}
---
name: roll-dice
description: Roll dice using a random number generator. Use when asked to roll a die (d6, d20, etc.), roll dice, or generate a random dice roll.
---

To roll a die, use the following command that generates a random number from 1
to the given number of sides:

```bash
echo $((RANDOM % <sides> + 1))
```

```powershell
Get-Random -Minimum 1 -Maximum (<sides> + 1)
```

Replace `<sides>` with the number of sides on the die (e.g., 6 for a standard
die, 20 for a d20).
````

That's it — one file, under 20 lines. Here's what each part does:

* **`name`** — A short identifier for the skill. Must match the folder name.
* **`description`** — Tells the agent when to use this skill. This is how the agent decides whether to activate it.
* **The body** — Instructions the agent follows when the skill activates. Here, the agent is instructed to generate a random number using a terminal command, substituting the number of sides from the user's request.

## Try it out

1. Open your project in VS Code.
2. Open the Copilot Chat panel.
3. Select **Agent** mode from the mode dropdown at the bottom of the chat panel.
4. Type `/skills` to confirm that `roll-dice` appears in the list. If it doesn't, check that the file is at `.agents/skills/roll-dice/SKILL.md` relative to your project root.
5. Ask: **"Roll a d20"**

The agent should activate the `roll-dice` skill. It may ask for permission to run a terminal command — allow it. It will run the command and return a random number between 1 and 20.

> [!NOTE]
>
> Tool-use reliability varies across models — some follow skill instructions and run commands consistently, while others may attempt to answer on their own. If the agent responds without running a terminal command, try selecting a different model from the model dropdown.

## How it works

Here's what happened behind the scenes:

1. **Discovery** — When the chat session started, the agent scanned default skill directories and found your skill. It read only the `name` and `description`, just enough to know when the skill might be relevant.

2. **Activation** — When you asked about rolling dice, the agent matched your question to the skill's description and loaded the full `SKILL.md` body into context.

3. **Execution** — The agent followed the instructions in the body, adapting the terminal command to the number of sides in your request.

This process uses **progressive disclosure** to let the agent access many skills without loading all their instructions up front.

## Next steps

You've created a working Agent Skill. From here:

* **[Best practices](/skill-creation/best-practices)** — How to write skills that are well-scoped and effective.
* **[Optimizing skill descriptions](/skill-creation/optimizing-descriptions)** — Test and improve your skill's description so it activates on the right prompts.
* **[Specification](/specification)** — The complete format reference for `SKILL.md` files.
* **[Example skills](https://github.com/anthropics/skills)** — Browse real-world skills on GitHub.