# Using scripts in skills
Source: https://agentskills.io/skill-creation/using-scripts

How to run commands and bundle executable scripts in your skills.

Skills can instruct agents to run shell commands and bundle reusable scripts in a `scripts/` directory. This guide covers one-off commands, self-contained scripts with their own dependencies, and how to design script interfaces for agentic use.

## One-off commands

When an existing package already does what you need, you can reference it directly in your `SKILL.md` instructions without a `scripts/` directory. Many ecosystems provide tools that auto-resolve dependencies at runtime.

> [tab] uvx
>
> [uvx](https://docs.astral.sh/uv/guides/tools/) runs Python packages in isolated environments with aggressive caching. It ships with [uv](https://docs.astral.sh/uv/).
>
> ```bash theme={null}
> uvx ruff@0.8.0 check .
> uvx black@24.10.0 .
> ```
>
> * Not bundled with Python — requires a separate install.
> * Fast. Caches aggressively so repeat runs are near-instant.

> [tab] pipx
>
> [pipx](https://pipx.pypa.io/) runs Python packages in isolated environments. Available via OS package managers (`apt install pipx`, `brew install pipx`).
>
> ```bash theme={null}
> pipx run 'black==24.10.0' .
> pipx run 'ruff==0.8.0' check .
> ```
>
> * Not bundled with Python — requires a separate install.
> * A mature alternative to `uvx`. While `uvx` has become the standard recommendation, `pipx` remains a reliable option with broader OS package manager availability.

> [tab] npx
>
> [npx](https://docs.npmjs.com/cli/commands/npx) runs npm packages, downloading them on demand. It ships with npm (which ships with Node.js).
>
> ```bash theme={null}
> npx eslint@9 --fix .
> npx create-vite@6 my-app
> ```
>
> * Bundled with Node.js — no extra install needed.
> * Downloads the package, runs it, and caches it for future use.
> * Pin versions with `npx package@version` for reproducibility.

> [tab] bunx
>
> [bunx](https://bun.sh/docs/cli/bunx) is Bun's equivalent of `npx`. It ships with [Bun](https://bun.sh/).
>
> ```bash theme={null}
> bunx eslint@9 --fix .
> bunx create-vite@6 my-app
> ```
>
> * Drop-in replacement for `npx` in Bun-based environments.
> * Only appropriate when the user's environment has Bun rather than Node.js.

> [tab] deno run
>
> [deno run](https://docs.deno.com/runtime/reference/cli/run/) runs scripts directly from URLs or specifiers. It ships with [Deno](https://deno.com/).
>
> ```bash theme={null}
> deno run npm:create-vite@6 my-app
> deno run --allow-read npm:eslint@9 -- --fix .
> ```
>
> * Permission flags (`--allow-read`, etc.) are required for filesystem/network access.
> * Use `--` to separate Deno flags from the tool's own flags.

> [tab] go run
>
> [go run](https://pkg.go.dev/cmd/go#hdr-Compile_and_run_Go_program) compiles and runs Go packages directly. It is built into the `go` command.
>
> ```bash theme={null}
> go run golang.org/x/tools/cmd/goimports@v0.28.0 .
> go run github.com/golangci/golangci-lint/cmd/golangci-lint@v1.62.0 run
> ```
>
> * Built into Go — no extra tooling needed.
> * Pin versions or use `@latest` to make the command explicit.

**Tips for one-off commands in skills:**

* **Pin versions** (e.g., `npx eslint@9.0.0`) so the command behaves the same over time.
* **State prerequisites** in your `SKILL.md` (e.g., "Requires Node.js 18+") rather than assuming the agent's environment has them. For runtime-level requirements, use the [`compatibility` frontmatter field](/specification#compatibility-field).
* **Move complex commands into scripts.** A one-off command works well when you're invoking a tool with a few flags. When a command grows complex enough that it's hard to get right on the first try, a tested script in `scripts/` is more reliable.

## Referencing scripts from `SKILL.md`

Use **relative paths from the skill directory root** to reference bundled files. The agent resolves these paths automatically — no absolute paths needed.

List available scripts in your `SKILL.md` so the agent knows they exist:

```markdown SKILL.md theme={null}
## Available scripts

- **`scripts/validate.sh`** — Validates configuration files
- **`scripts/process.py`** — Processes input data
```

Then instruct the agent to run them:

````markdown SKILL.md theme={null}
## Workflow

1. Run the validation script:
   ```bash
   bash scripts/validate.sh "$INPUT_FILE"
   ```

2. Process the results:
   ```bash
   python3 scripts/process.py --input results.json
   ```
````

> [!NOTE]
>
> The same relative-path convention works in support files like `references/*.md` — script execution paths (in code blocks) are relative to the **skill directory root**, because the agent runs commands from there.

## Self-contained scripts

When you need reusable logic, bundle a script in `scripts/` that declares its own dependencies inline. The agent can run the script with a single command — no separate manifest file or install step required.

Several languages support inline dependency declarations:

> [tab] Python
>
> [PEP 723](https://peps.python.org/pep-0723/) defines a standard format for inline script metadata. Declare dependencies in a TOML block inside `# ///` markers:
>
> ```python scripts/extract.py theme={null}
> # /// script
> # dependencies = [
> #   "beautifulsoup4",
> # ]
> # ///
>
> from bs4 import BeautifulSoup
>
> html = '<html><body><h1>Welcome</h1><p class="info">This is a test.</p></body></html>'
> print(BeautifulSoup(html, "html.parser").select_one("p.info").get_text())
> ```
>
> Run with [uv](https://docs.astral.sh/uv/) (recommended):
>
> ```bash theme={null}
> uv run scripts/extract.py
> ```
>
> `uv run` creates an isolated environment, installs the declared dependencies, and runs the script. [pipx](https://pipx.pypa.io/) (`pipx run scripts/extract.py`) also supports PEP 723.
>
> * Pin versions with [PEP 508](https://peps.python.org/pep-0508/) specifiers: `"beautifulsoup4>=4.12,<5"`.
> * Use `requires-python` to constrain the Python version.
> * Use `uv lock --script` to create a lockfile for full reproducibility.

> [tab] Deno
>
> Deno's `npm:` and `jsr:` import specifiers make every script self-contained by default:
>
> ```typescript scripts/extract.ts theme={null}
> #!/usr/bin/env -S deno run
>
> import * as cheerio from "npm:cheerio@1.0.0";
>
> const html = `<html><body><h1>Welcome</h1><p class="info">This is a test.</p></body></html>`;
> const $ = cheerio.load(html);
> console.log($("p.info").text());
> ```
>
> ```bash theme={null}
> deno run scripts/extract.ts
> ```
>
> * Use `npm:` for npm packages, `jsr:` for Deno-native packages.
> * Version specifiers follow semver: `@1.0.0` (exact), `@^1.0.0` (compatible).
> * Dependencies are cached globally. Use `--reload` to force re-fetch.
> * Packages with native addons (node-gyp) may not work — packages that ship pre-built binaries work best.

> [tab] Bun
>
> Bun auto-installs missing packages at runtime when no `node_modules` directory is found. Pin versions directly in the import path:
>
> ```typescript scripts/extract.ts theme={null}
> #!/usr/bin/env bun
>
> import * as cheerio from "cheerio@1.0.0";
>
> const html = `<html><body><h1>Welcome</h1><p class="info">This is a test.</p></body></html>`;
> const $ = cheerio.load(html);
> console.log($("p.info").text());
> ```
>
> ```bash theme={null}
> bun run scripts/extract.ts
> ```
>
> * No `package.json` or `node_modules` needed. TypeScript works natively.
> * Packages are cached globally. First run downloads; subsequent runs are near-instant.
> * If a `node_modules` directory exists anywhere up the directory tree, auto-install is disabled and Bun falls back to standard Node.js resolution.

> [tab] Ruby
>
> Bundler ships with Ruby since 2.6. Use `bundler/inline` to declare gems directly in the script:
>
> ```ruby scripts/extract.rb theme={null}
> require 'bundler/inline'
>
> gemfile do
>   source 'https://rubygems.org'
>   gem 'nokogiri'
> end
>
> html = '<html><body><h1>Welcome</h1><p class="info">This is a test.</p></body></html>'
> doc = Nokogiri::HTML(html)
> puts doc.at_css('p.info').text
> ```
>
> ```bash theme={null}
> ruby scripts/extract.rb
> ```
>
> * Pin versions explicitly (`gem 'nokogiri', '~> 1.16'`) — there is no lockfile.
> * An existing `Gemfile` or `BUNDLE_GEMFILE` env var in the working directory can interfere.

## Designing scripts for agentic use

When an agent runs your script, it reads stdout and stderr to decide what to do next. A few design choices make scripts dramatically easier for agents to use.

### Avoid interactive prompts

This is a hard requirement of the agent execution environment. Agents operate in non-interactive shells — they cannot respond to TTY prompts, password dialogs, or confirmation menus. A script that blocks on interactive input will hang indefinitely.

Accept all input via command-line flags, environment variables, or stdin:

```
# Bad: hangs waiting for input
$ python scripts/deploy.py
Target environment: _

# Good: clear error with guidance
$ python scripts/deploy.py
Error: --env is required. Options: development, staging, production.
Usage: python scripts/deploy.py --env staging --tag v1.2.3
```

### Document usage with `--help`

`--help` output is the primary way an agent learns your script's interface. Include a brief description, available flags, and usage examples:

```
Usage: scripts/process.py [OPTIONS] INPUT_FILE

Process input data and produce a summary report.

Options:
  --format FORMAT    Output format: json, csv, table (default: json)
  --output FILE      Write output to FILE instead of stdout
  --verbose          Print progress to stderr

Examples:
  scripts/process.py data.csv
  scripts/process.py --format csv --output report.csv data.csv
```

Keep it concise — the output enters the agent's context window alongside everything else it's working with.

### Write helpful error messages

When an agent gets an error, the message directly shapes its next attempt. An opaque "Error: invalid input" wastes a turn. Instead, say what went wrong, what was expected, and what to try:

```
Error: --format must be one of: json, csv, table.
       Received: "xml"
```

### Use structured output

Prefer structured formats — JSON, CSV, TSV — over free-form text. Structured formats can be consumed by both the agent and standard tools (`jq`, `cut`, `awk`), making your script composable in pipelines.

```
# Whitespace-aligned — hard to parse programmatically
NAME          STATUS    CREATED
my-service    running   2025-01-15

# Delimited — unambiguous field boundaries
{"name": "my-service", "status": "running", "created": "2025-01-15"}
```

**Separate data from diagnostics:** send structured data to stdout and progress messages, warnings, and other diagnostics to stderr. This lets the agent capture clean, parseable output while still having access to diagnostic information when needed.

### Further considerations

* **Idempotency.** Agents may retry commands. "Create if not exists" is safer than "create and fail on duplicate."
* **Input constraints.** Reject ambiguous input with a clear error rather than guessing. Use enums and closed sets where possible.
* **Dry-run support.** For destructive or stateful operations, a `--dry-run` flag lets the agent preview what will happen.
* **Meaningful exit codes.** Use distinct exit codes for different failure types (not found, invalid arguments, auth failure) and document them in your `--help` output so the agent knows what each code means.
* **Safe defaults.** Consider whether destructive operations should require explicit confirmation flags (`--confirm`, `--force`) or other safeguards appropriate to the risk level.
* **Predictable output size.** Many agent harnesses automatically truncate tool output beyond a threshold (e.g., 10-30K characters), potentially losing critical information. If your script might produce large output, default to a summary or a reasonable limit, and support flags like `--offset` so the agent can request more information when needed. Alternatively, if output is large and not amenable to pagination, require agents to pass an `--output` flag that specifies either an output file or `-` to explicitly opt in to stdout.